# Ecosystem tests

These tests install the SDK from an `npm pack` tarball into small projects and run them against a local mock server (`mock-server.mjs`).
This checks what users actually get across runtimes, module systems, TypeScript configs, package managers and bundlers.

```sh
pnpm test:ecosystem                          # build, pack and run every project
pnpm test:ecosystem node-ts-esm 'browser-*'  # run projects by name or glob
pnpm test:ecosystem --list                   # list projects and known failures
pnpm test:ecosystem --skip-build --skip-pack # reuse .pack/anthropic-ai-sdk.tgz
pnpm test:ecosystem --node-versions 20,22,24 # run the Node projects once per installed Node major
pnpm test:ecosystem --only node              # only the projects --node-versions repeats; --only non-node is the rest
```

`--keep` keeps the temp copies (failed projects are always kept) and `--jobs N` runs projects in parallel.
`--node-versions` finds each major where actions/setup-node, nvm, fnm or volta install it, or in `$ECOSYSTEM_NODE_<major>` (a bin directory).
`--only node` keeps the projects that set `perNodeVersion` and `--only non-node` keeps the others, so the two never overlap and together cover every project.
CI runs these tests from `.github/workflows/ecosystem-tests.yml`, split into one `--only node` job per Node major and one `--only non-node` job.

## Shared test cases

`shared/cases.ts` holds the SDK calls every project runs (they throw on failure and use only web-standard globals) and `shared/type-tests.ts` the `@ts-expect-error` checks every project compiles; a project's own files just register the cases with its test runner or harness and add what is specific to that project (module resolution, runtime-specific uploads, extra compiler flags).
The runner copies `shared/` into each project's temp copy as `./shared/`; it is git-ignored inside project directories, so copy or symlink it there to work on a project in place.

## Adding a project

Create `ecosystem-tests/<name>/project.json` with these fields (the runner picks up any directory that has one):

- `description`: what the project covers.
- `steps`: commands (argv arrays) to run in order after install.
- `packageManager`: `npm`, `pnpm`, `yarn` or `bun`. This decides the install command.
- `requires`: binaries that must be on `PATH`, for example `["deno"]`. If one is missing the project is skipped, unless it was named on the command line.
- `minNodeVersion`: optional. The project is skipped on older Node versions.
- `perNodeVersion`: optional. With `--node-versions`, run the project once per listed major instead of once under the current `node`.
- `knownFailure`: optional. Why the project currently fails because of an SDK bug. A failing step then reports `XFAIL` instead of failing the run (a failing install still fails it), and `XPASS` (which fails the run) once it passes, so the field gets removed. Put the failing step last so the other steps still run.

Pin every dependency to an exact version and commit the lockfile.
Do not list `@anthropic-ai/sdk` in `package.json`: the runner does a frozen install from the lockfile and then adds `../.pack/anthropic-ai-sdk.tgz` on top, so the lockfile never pins a previous build of the SDK.
Between those two steps it overrides the SDK's own dependencies in the temp copy's `package.json` with tarballs of the copies in the repo's `node_modules`, so every project gets the versions the root `pnpm-lock.yaml` pins.
Neither install step runs dependency lifecycle scripts (`--ignore-scripts` and its equivalents), so a project cannot rely on a `postinstall`; prebuilt binaries that ship as `optionalDependencies` (esbuild, workerd, rolldown) still work.
Type-check with `skipLibCheck: false` so the published types are checked too.
Steps get `ANTHROPIC_BASE_URL` (the mock server) and `ANTHROPIC_API_KEY` in their environment, so `new Anthropic()` needs no options.
The key is not a credential: it is a fixed fake value that only the mock server accepts.
Code that has to name a key explicitly (a bundler `define`, a Worker binding) reads the same value from `ECOSYSTEM_TESTS_FAKE_KEY`; never reference `ANTHROPIC_API_KEY` explicitly in a project.
Import the cases from `./shared/cases` (see above) and add the project's `shared` directory to its tsconfig `include` so `shared/type-tests.ts` is checked too.
The mock server answers a request the SDK built incorrectly with a 4xx whose message starts with `mock:`, so the test fails at the call that sent it.
Each project runs from a temp copy next to a copy of `.pack/`, so nothing resolves from the repo's `node_modules`.
